Skip to main content

How can I create and manage projects?

Projects are available to all users, including those with free Claude accounts. Free users can create a maximum of five projects.

This article describes classic projects. On Team and Enterprise plans where an owner turned on the new version of projects (beta), you can create either kind. Learn more about the new version of projects.

How to create a project

  1. Hover over the left side of your account and click “Projects,” or navigate directly to this section: claude.ai/projects.

  2. Click "+ New Project" in the upper right corner.

  3. Give your project a name and description (note that Claude will not have access to these details). If you see Project coordinator, turn it off to create a classic project.

  4. If you are on a Team or Enterprise plan, choose the visibility settings:

    • Keep it private: Only you and members you invite can view or use this project.

    • Share with your broader organization: Everyone in your organization can view and use this project (where enabled by administrators).

  5. If you're on an Enterprise plan and your organization requires project tags, set a value for each required tag. See Track spend by cost code with project tags. Tag names and values are visible to all users in your organization, so keep sensitive information out of them.

Once your project is set up, you can initiate chats with Claude within the project. Claude Duet can also work with your projects, and you can choose which ones it sees. It can't message classic projects. Learn more about using Claude Duet with your projects.

Add content to project knowledge

You'll find the project knowledge base on the right side of your project's main page. Anything you upload to this space will be used across all of your chats within that project.

Add content to your project knowledge base

  1. Click on the "+" button to add content to the project.

  2. Upload relevant documents, text files, or code snippets.

  3. Claude will process this information and use it as context in your chats within the project.

  4. If you are using a paid Claude plan, when your project knowledge approaches the context window limit, Claude will automatically enable RAG mode to expand your project's capacity.

Add project instructions to your project knowledge base

  1. Click on "Set project instructions."

  2. Add instructions for how you'd like Claude to behave and respond and click "Save instructions."

  3. Claude will use these instructions for all the chats within the project.

Note: Context is not shared across chats within a project unless the information is added into the project knowledge base.


Share projects

If you're on a Team or Enterprise plan, you can share projects with other users in your organization, unless your admin has turned off project sharing. See If you can't share projects for what to expect. The new version of projects (beta) can't be shared.

To share a project

  1. Open the project you want to share.

  2. Click the "Share project" button to the right of the project name.

  3. Add individual members using their name or email address, or copy and paste a list of email addresses for bulk sharing.

  4. Select the appropriate permission level for each member:

    • Can view: Members can see project contents, knowledge, and instructions, and chat within the project, but cannot edit it.

    • Can edit: Members can modify project instructions and knowledge, update member settings, add project tags on Enterprise plans, and actively contribute to the project.

  5. Click "Share" to send invitations.

Manage shared project access

  • To change permissions: Open the sharing menu and select a new role for the member.

  • To view who has access: The sharing menu shows all current members and their permission levels.

  • To remove access: The project creator can click on the member's current role and select "Remove access."

Find shared projects

Your Projects page has three tabs: "Your projects," "Organization," and "Shared with you." "Your projects" lists the projects you created, and "Organization" lists projects that other members have shared with your organization. If you can't find a project, check all three tabs.


Pin projects for quick access

Pinning a project allows for quick access from your projects and chats list, visible when hovering over the left side of your account. You can pin a project from two different areas:

From the “Projects” page

  1. Locate the project on the “Projects” page.

  2. Click on the three dots ("..." button) on the upper right corner of the project.

  3. Select "Pin" from the menu that appears.

From the project

  1. Open the relevant project.

  2. Click on the pin icon in the upper right corner.

  3. The project will now appear in your pinned items in the left side panel of your account.


How to move chats into projects

You can move a standalone chat into a project by clicking on the three-dot menu "···" next to the chat name, then "Add to project."

Browse or search for the correct project in the Move chat modal that appears, then click on it to move the chat.

You can also remove chats from projects, or move them between projects, using the same dropdown menu within the chat:


Manage Claude’s memory in projects

Memory is on by default for Free, Pro, Max, and Ultra plans on the web, Claude Desktop, and Claude Mobile. On Team and Enterprise plans, owners control whether memory is available.

Each project has its own memory. While working in a project, Claude uses the project's memory alongside your memory from chats outside of projects, but not memory from other projects. New memory is saved to the project, and if you have memory turned on, Claude can reference it in chats outside of projects too. To keep a project's memory separate, turn off "Use account memory" under Memory on the project's page.

You can turn memory off for a single chat, inside or outside a project, by turning off "Memory" in the "+" menu before you send your first message. A project chat started this way doesn't use or add to the project's memory.

Refer to our article on chat search and memory for more information: What is Claude’s memory?


How to archive projects

Archiving is a way to organize your projects and declutter your project list. It's particularly useful for completed projects or those you're not actively working on but may need to reference in the future.

Important: Archiving a project doesn't reset its sharing permissions or remove members. All members, permission levels, and project knowledge are preserved, and everything is restored exactly as it was when you unarchive the project. To revoke someone's access, remove them in the project's sharing settings.

Here's what you need to know about archiving:

  • Archived projects will appear at the bottom of your main projects list.

  • You can still access conversations from archived projects.

  • There is no way to delete archived projects at this time (you must unarchive it first).

To archive a project, follow these steps

  1. Navigate to the project you want to archive.

  2. Click on the three dots ("..." button) in the upper right corner.

  3. Confirm that you want to archive the project.

How to access archived projects

You can access an archived project in the archived projects tab on the Projects page.

How to unarchive a project

There are two ways to make archived project active again:

From the archived projects tab

  1. Locate the archived project.

  2. Click on the three dots ("..." button) in the upper right corner.

  3. Select "Unarchive" from the menu that appears.

From the project

  1. Navigate to the archived project.

  2. Click on the three dots ("..." button) in the upper right corner.

  3. Confirm that you want to unarchive the project.


Delete projects

Important: Deleting a project is permanent. You can't restore a deleted project or its chats, files, and instructions. If you might need the project again, archive it instead. It's not possible to delete archived projects. To see the option to delete an archived project, you must unarchive it first. If you upgraded a project, keep the original. If you delete it, its chats are permanently deleted and disappear from the new project too.

From the “Projects” page

  1. Locate the project on the Projects page.

  2. Click on the three dots ("..." button) on the upper right corner of the project.

  3. Select "Delete" from the menu that appears.

  4. Confirm deletion in the pop-up by clicking "Yes, delete."

From the project

  1. Navigate to the project

  2. Click on the three dots ("..." button) next to the pin.

  3. Select "Delete."

  4. Confirm deletion in the pop-up by clicking "Yes, delete."

Did this answer your question?