Skip to main content

Manage project visibility and sharing

Project visibility and sharing features are available to users on Team or Enterprise plans. This article assumes that public projects and project sharing are enabled for your organization. Admins can turn either off. For more information, see Control project sharing for your organization. This article covers classic projects. The new version of projects (beta) are private to the user who creates them and can't be shared.

Sharing a project with a group requires an Enterprise plan and is currently in beta.

Understand the two project visibility options

When creating a project on a Team or Enterprise plan, you can choose between two initial visibility options:

  • Public: Everyone in your organization can view and use the project.

  • Private: Only invited members can view and use the project.

What are public projects?

If you choose to share a project with the rest of your organization upon creation, this means that any other member of your team can find it by browsing or searching the Organization tab in the Projects section, and use it to start a chat. Even if a project is public, your chats within that project will be private and inaccessible to other members of your organization unless you manually share them.

Can I change a project from public to private?

Yes, you can switch the visibility of a project you created as public to private at any time by opening the project and clicking the “Share” button to the right of the project name.

Click “Everyone at [your organization]” under General access and select “Only people invited” to change the project from public to private.

What are private projects?

Choosing “Only people invited” keeps your project private so that you are the only user with access by default. All content within the project (chats, project knowledge, and artifacts) remains inaccessible to other members unless they are explicitly invited.

Can I change a project from private to public?

Yes, you can switch the visibility of a project you created as private to public at any time by opening the project and clicking the “Share” button to the right of the project name.

Click “Only people invited” under General access and select “Everyone at [your organization]” to change the project from private to public.

Add and remove access to private projects

To add members to a private project

  1. Click the "Share" button to the right of the project name.

  2. In the window that appears, add people from your organization by name or email address. On Enterprise plans, you can also add a group if its visibility settings allow project sharing. Groups appear in the results with a group icon and the label Group.

  3. Select the appropriate permission level:

    • Can view: Members can see project contents, knowledge, and instructions, and chat within the project, but cannot edit it.

    • Can edit: Members can modify project instructions and knowledge, update member settings, add project tags on Enterprise plans, and actively contribute to the project. Tag names and values are visible to all users in your organization, so keep sensitive information out of them.

This will share the project and knowledge base with the member, but your chats will remain private unless you choose to share them.

To remove members from a private project

  1. A project member with "Can edit" permissions can open the project's "Share" menu.

  2. Click on the role to the right of the member's name.

  3. Select "Remove access."

  4. After being removed, they will no longer be able to access this project or its content.

Add members in bulk

You can add multiple users at once by copying and pasting a list of email addresses into the Add people or groups field after clicking “Share."

Share a project with a group

Sharing a project with a group is currently in beta for Enterprise plans.

On Enterprise plans, you can share a project with a group instead of adding each member individually. Access follows group membership, so members who join the group later get access automatically, and members who leave lose it.

Before you can share with a group, an admin needs to turn on Share resources with this group in the group's visibility settings. See Manage groups and group spend limits on Enterprise plans.

  1. Click the "Share" button to the right of the project name.

  2. Type the group name in the Add people or groups field.

  3. Select the group from the results.

  4. Select "Can view" or "Can edit."

  5. Click "Share."

A few things to know:

  • A newly visible group can take a few minutes to appear in the picker.

  • Access changes can take up to five minutes to apply.

  • Group members only get access if they're also members of the organization the project belongs to. A group can span child organizations, but a shared project stays scoped to its own organization.

  • Once a project is shared with a group, every member of that group can open it, even if the group isn't visible to their organization. Visibility controls who can find a group in the picker, not who can reach a project that's already shared.

  • If a member leaves a group, they lose access to projects shared through it unless they have access another way.

  • Deleting a group removes its access to any projects shared with it.

Email notifications

When someone shares a project with you, you'll receive an email notification letting you know about the new shared project and your permission level.
​

“Shared with you” tab

Projects that have been shared with you will appear in a "Shared with you" tab on your Projects section, making it easy to find and access collaborative work.

What happens when archiving a shared project?

Archiving a project doesn't reset its sharing permissions or remove members. All members, permission levels, and project knowledge are preserved, and everything is restored exactly as it was when you unarchive the project. To revoke someone's access, remove them in the project's sharing settings before or after archiving.

If you can't share projects

Owners can turn off project sharing for your organization. On Enterprise plans, they can also turn it off for specific roles. When sharing is off for you:

  • You can still open a project's “Share” menu, but you'll see "Project sharing is turned off by your administrator." You can't add new users or groups.

  • You can still change or remove existing access.

  • Projects that are already shared stay shared, and users who already have access keep it.

  • If sharing is off for your whole organization, public projects become private, so people who only had access because a project was public lose it. They stay private if your admin turns sharing back on.

Contact your admin if you need to share a project.

Share and unshare chats

Chats within a project are not shared by default.

To share a chat

  1. Click the "Share" button in the upper right corner of your chat.

  2. Click the "Share" button in the pop-up to create a shareable link.

The chat snapshot includes all messages that were sent prior to sharing the chat, including any artifacts. All messages sent after sharing a chat will remain private by default. However, you can choose to update the shared snapshot to include new messages.

To update a shared chat

  1. Open the "Share" menu.

  2. Click “Update" next to “New messages since last shared” to include any new messages in the shared snapshot.

To unshare a chat

  1. Navigate to the "Share" menu.

  2. Click the visibility dropdown.

  3. Change the chat from "Shared" to "Private" to disable the direct link.

Did this answer your question?